# Building Effective Agents Cookbook

Reference implementation for [Building Effective Agents](https://anthropic.com/research/building-effective-agents) by Erik Schluntz and Barry Zhang.

This repository contains example minimal implementations of common agent workflows discussed in the blog:

- Basic Building Blocks
  - Prompt Chaining
  - Routing
  - Multi-LLM Parallelization
- Advanced Workflows
  - Orchestrator-Subagents
  - Evaluator-Optimizer

## Getting Started
See the Jupyter notebooks for detailed examples:

- [Basic Workflows](basic_workflows.ipynb)
- [Evaluator-Optimizer Workflow](evaluator_optimizer.ipynb) 
- [Orchestrator-Workers Workflow](orchestrator_workers.ipynb)
- [Async Multi-Agent Orchestration](async_multi_agent_orchestration.ipynb)
- [Multi-Agent Teams Under Latency Pressure and Budgets](latency_multi_agent.ipynb)
- [Build a Self-Improving Harness from Human Feedback](self_improving_harness/self_improving_harness.ipynb)
